Claude
Your thinking partner for big ambitions: work through a problem, pressure-test a draft, or make sense of a dataset in conversation.
Start here
Claude 101
Learn to use Claude for everyday work, from your first conversation and effective prompting to projects, artifacts, skills, and connected tools.
Getting started with Claude
What Claude can do, how to write your first prompt, and how to set up a task with your own files and tools.
Intro to Projects
Learn how Projects can streamline your workflow with Claude for more organized and efficient conversations.
For admins and IT
Rolling Claude out to your org? Admin guides for identity, governance, and enablement.
Try a task
View allAdapt content across platforms
Transform one piece of content into multiple formats adapted for different platforms and audiences.
Analyze campaign performance
Analyze campaign performance data to identify your best and worst performing channels, then get specific budget reallocation recommendations for next quarter.
Analyze fundraising performance
Analyze performance across email, events, direct mail, social media, and other channels to identify highest-return investments and optimize resource allocation for maximum fundraising impact.
Analyze patterns in user feedback
Find recurring themes and pain points across user feedback to separate meaningful patterns from noise.
Apply a formula as you learn it
Claude builds a blank scatter right in the conversation — you place the points, drag them, watch what happens to the fit. For when you can do the calculation but don't yet have a feel for it.
Bring your whiteboard lesson to life
Work through how to teach a concept with Claude sketching alongside. The visual streams in as part of the back-and-forth — a thinking tool for your prep first, and a teaching tool if you take it further.
Learn more
View all- Build and share tools in Claude with custom artifactsTutorial9 minTutorial9 min
- Choosing a Claude model for knowledge workersTutorial7 minTutorial7 min
- Claude Enterprise Administrator GuideTutorial20 minTutorial20 min
- Claude for financial services overviewTutorial4 minTutorial4 min
- Claude for nonprofits partnership guide for all usersTutorial2 minTutorial2 min
- Claude for nonprofits partnership success guide for adminsTutorial4 minTutorial4 min