Claude Code
Build software with Claude. Plan, write, debug, and ship wherever you code.
Start here
Claude Code 101
An agentic coding tool that lives in your terminal. Learn what Claude Code is, how it works, and the core workflows for getting real work done with it.
Course12 lessons · 1 quiz1.5 hr
Your first day
Install, sign in, and ship your first change. The path from zero to a working session.
code.claude.com
Giving Claude context
CLAUDE.md and prompting habits that give Claude the context it needs.
code.claude.com
For admins and IT
Deploying Claude Code across your org? Guides for setup, governance, and rollout.
Learn more
View allDocs and reference
- IDE and terminal setup code.claude.com(opens in new tab)code.claude.com
- Workflows that stick code.claude.com(opens in new tab)code.claude.com
- CLAUDE.md files claude.com(opens in new tab)claude.com
- MCP servers code.claude.com(opens in new tab)code.claude.com
- Hooks claude.com(opens in new tab)claude.com
- Building skills claude.com(opens in new tab)claude.com
- Building agents with skills claude.com(opens in new tab)claude.com
- Subagents code.claude.com(opens in new tab)code.claude.com
- The .claude directory code.claude.com(opens in new tab)code.claude.com
- How the context window works code.claude.com(opens in new tab)code.claude.com