Claude Cowork
Hand off work you can steer anywhere. Brief Claude on a task, step away, and come back to results ready for your review.
Start here
Introduction to Claude Cowork
Delegate multi-step work to Claude in Cowork: set up workspaces, give context, run task loops, and use plugins for research, documents, and browser tasks.
Get started in Claude Cowork in three steps
The three setup steps before your first task: open Claude, run the guided setup, and point Cowork at where the work lives.
Customize Claude
The set up that makes Claude specific to your work or team.
For admins and IT
Rolling Cowork out to your org? Start with the enterprise admin guide and the rollout playbook.
Try a task
View allAccount research
A one-page brief on what changed and where you fit.
Account tracking
Account health in green/yellow/red with this week's two moves.
Adapt a standard textbook page to every reading level
Claude Opus 5.5 reads a single source page in detail and returns a finished file for each audience that needs it. Here, one textbook spread becomes a slide deck and reading handouts at three levels.
Answer the ad-hoc data question
The query, the chart, and the plain-English answer.
Audit a folder of visual assets against your guidelines
In Claude Cowork, Claude Opus 5.5 can read a large folder of image exports at high resolution to spot off-brand colors, outdated logos, and missing legal copy. Point Claude at your assets folder and your brand guidelines, and get back a categorized list of violations with a confidence rating on each one.
Build a campaign brief
A formatted campaign brief from rough notes.
Learn more
View all- Delegating your first task in Claude CoworkTutorial4 minTutorial4 min
- Using Claude Cowork for sales: research any account before the first callTutorial15 minTutorial15 min
- Using Claude Cowork for marketing ops: run a weekly review that preps itselfTutorial15 minTutorial15 min
- Using Claude Cowork for legal: answer fast questions on past decisionsTutorial15 minTutorial15 min
- How to customize plugins in ClaudeTutorial6 minTutorial6 min
- How to build a plugin from scratch in ClaudeTutorial15 minTutorial15 min
- Working with Claude Fable 5 in Claude Cowork claude.com—(opens in new tab)claude.com
- Use Claude Cowork safely support.claude.com—(opens in new tab)support.claude.com
- Schedule recurring tasks support.claude.com—(opens in new tab)support.claude.com
- Use live artifacts support.claude.com—(opens in new tab)support.claude.com