Claude Platform
Build Claude into your products. Go from first call to production with the API, Claude Console, and MCP.
Start here
Claude Platform 101
Build on the Claude Platform from your first API call, so Claude can become part of your product.
Course13 lessons · 1 quiz1.5 hr
Building with the Claude API
The full spectrum of working with Anthropic models using the Claude API: prompting, tool use, RAG, agents, MCP, and production patterns.
Course67 lessons · 8 quizzes9 hr
Introduction to Model Context Protocol
Build MCP servers and clients from scratch with the Python SDK, covering the three core primitives—tools, resources, and prompts—that connect Claude to external services.
Course10 lessons · 1 quiz1 hr
Learn more
View all- Tool use with the Messages APICourse9 lessons · 1 quizCourse9 lessons · 1 quiz
- Introduction to evalsCourse4 lessons · 1 quizCourse4 lessons · 1 quiz
- Model Context Protocol: Advanced topicsCourse11 lessons · 1 quizCourse11 lessons · 1 quiz
- Claude with Amazon BedrockCourse65 lessons · 8 quizzesCourse65 lessons · 8 quizzes
- Claude on Google CloudCourse66 lessons · 9 quizzesCourse66 lessons · 9 quizzes
- Building effective agents www.anthropic.com—(opens in new tab)www.anthropic.com
- Writing effective tools for agents www.anthropic.com—(opens in new tab)www.anthropic.com
- Effective context engineering for AI agents www.anthropic.com—(opens in new tab)www.anthropic.com
- How we built our multi-agent research system www.anthropic.com—(opens in new tab)www.anthropic.com
- Contextual retrieval www.anthropic.com—(opens in new tab)www.anthropic.com
- Prompt engineering overview platform.claude.com—(opens in new tab)platform.claude.com