Claude Tag
For work that belongs to the team. Tag Claude in Slack, delegate in the open, and keep everyone in the loop.
Start here
Introduction to Claude Tag
Claude Tag brings Claude into your team's Slack workspace. Learn where to hand it work, how to steer and correct it, and the habits that help you and your team get more from it over time.
Course11 lessons · 1 quiz2.5 hr
Best practices for using Claude Tag
How to work with Claude Tag across your org: setting up where it has context, writing a task that goes well, and moving from one-off requests to work it runs on its own.
Tutorial10 min
Tasks to try with Claude Tag in your workspace
A catalog of tasks to try handing to Claude Tag once it's in your workspace, each with the prompt that starts it and what comes back.
Tutorial9 min
Try a task
View allLearn more
View all- Getting started with Claude TagTutorial3 minTutorial3 min
- Hand Claude Tag your first task claude.com—(opens in new tab)claude.com
- How Claude Tag works claude.com—(opens in new tab)claude.com
- Claude Tag use case library claude.com—(opens in new tab)claude.com
- Good habits for scoping and reviewing work claude.com—(opens in new tab)claude.com
- What Claude Tag remembers claude.com—(opens in new tab)claude.com
- Scheduled jobs and channel watching claude.com—(opens in new tab)claude.com
- How Anthropic works with Claude Tag in Slack www.anthropic.com—(opens in new tab)www.anthropic.com
Docs and reference
- Set up Claude Tag claude.com(opens in new tab)claude.com
- Add connections claude.com(opens in new tab)claude.com
- Set a spend limit claude.com(opens in new tab)claude.com
- Security and data handling claude.com(opens in new tab)claude.com
- What is Claude Tag? support.claude.com(opens in new tab)support.claude.com